# agents-md

`AGENTS.md` read the way Claude Code reads `CLAUDE.md`, as a plugin, under
one option, `instructionFiles`:

- `claude-md`: only `CLAUDE.md` is loaded, by the engine, as today. The plugin
  adds nothing.
- `claude-md-or-agents-md` (the default): a project with no instruction files
  of its own gets its `AGENTS.md` files instead, loaded exactly where and how
  `CLAUDE.md` would be. "Of its own" is read off what the engine loaded for
  the context: a `CLAUDE.md`, `.claude/CLAUDE.md` or `CLAUDE.local.md` in any
  directory from the root down to the working directory leaves the whole
  project to the engine, and the plugin stays out (the organization's managed
  file, the person's `~/.claude/CLAUDE.md`, a `.claude/rules` file and an
  added directory's `CLAUDE.md` do not count, as the nested walk does not see
  them either). With none, every `AGENTS.md` and `.claude/AGENTS.md` on that
  path joins the instruction files the engine renders, and a `Read` under a
  subdirectory attaches that directory's `AGENTS.md` unless a `CLAUDE.md`
  there claims it.
- `claude-md-and-agents-md`: every `AGENTS.md` is loaded beside `CLAUDE.md`,
  up and down the tree; a file `CLAUDE.md` already `@`-imports, or is a link
  to, is not loaded a second time (compared by path, then by content).
- `managed-only`: the project's checked-in and private instruction files and
  the person's own are dropped from the context; the organization's managed
  `CLAUDE.md` and the engine's memory stay. The engine's nested `CLAUDE.md`
  attachments on `Read` are not an event yet and still arrive. (The engine's
  `claudeMdExcludes` setting also exists, for user, project and local files,
  and applies to the `AGENTS.md` files this plugin reads too.)

How the files reach the model is the engine's doing, not the plugin's:
`prompt.context` hands a hook the instruction files behind `claudeMd`
(`{ path, kind, content, parent? }`, kinds `managed`, `user`, `project`,
`local`, `memory`, in load order) and a hook answers the list changed. The
engine then renders `claudeMd` from the answered files with its own preamble
and framing, announces them by name, and keeps only the `managed` ones for an
agent that omits project instructions (Explore, Plan, a custom agent with
`omitClaudeMd`). So an `AGENTS.md` this plugin adds as a `project` file is, to
everything downstream, a project instruction file: same place in the context,
same framing, same omission rules, same announcement. An organization's
prepended plugin on `prompt.context` sits above this one and has the last
word on the files.

`hooks/register.ts` is the module; everything under `hooks/` is its parts,
importing `claude-code` and one another alone. `tests/` runs under
`claude plugin test <this folder>`.

## Setting the option

As a built-in its option is the `/config` row "Project instructions", a
picker over the four values, each described there. By hand it is

```json
{
  "pluginConfigs": {
    "agents-md@builtin": {
      "options": { "instructionFiles": "claude-md-and-agents-md" }
    }
  }
}
```

in user settings (`~/.claude/settings.json`), `--settings`, or managed
settings; a project's `.claude/settings.json` is not read for plugin
options. Changing it reloads the module, and the next context the engine
builds (the next turn after the reload, a new conversation, `/clear`, a
compaction) carries the new mode's files. A hand-typed value outside the
four is told once in the transcript and reads as the default. `/plugin`
lists the plugin among the built-ins, where a person can turn it off; with
it off the engine reads `CLAUDE.md` alone. No hooks setting or CLI mode turns
it off (`disableAllHooks`, `allowManagedHooksOnly` and `--bare` govern
settings hooks and installed plugins, not built-ins); where the engine loads
no instruction files (`--bare` without `--add-dir`, `--safe-mode`,
`CLAUDE_CODE_DISABLE_CLAUDE_MDS`) its walk finds none and it adds none,
`CLAUDE.md` and `AGENTS.md` alike.

The option was first keyed `projectInstructions`, with the values `claude`,
`agents-fallback`, `both` and `none`. A value still stored under that key is
honoured for now while `instructionFiles` reads as its default: `none` as
`managed-only`, `claude` as `claude-md`, `agents-fallback` as
`claude-md-or-agents-md`, `both` as `claude-md-and-agents-md`, any other
value as `claude-md` (which adds nothing, never as the default, which loads
`AGENTS.md`); the first `session.start` of a load says in the transcript how
it was read. Once `instructionFiles` is set to anything but its default, the
old key is not read and the transcript says to remove it.

Run from this folder instead (`claude --plugin-dir mods/agents-md`), the
same entry is keyed `"agents-md"`.

## What it hooks

| event | what the hook does |
| --- | --- |
| `session.start` | in every mode: passes the start straight through and floats the usage row for the configured mode, never awaited; the first start of a load logs how a stored `projectInstructions` value is read. The session's start never waits on this plugin |
| `prompt.context` | under `claude-md-or-agents-md` and `claude-md-and-agents-md`: walks `$.fs.ancestors` for the `AGENTS.md` files above the working directory and answers them as `project` instruction files, each `@` import its own entry after its file, each placed where a project file of its directory stands (root first, before the first deeper project file, else after the last project file, before memory); files the engine already holds by path or by content are left out; under `claude-md-or-agents-md` it answers nothing when the project has a `CLAUDE.md` of its own (among the handed files, else found by a `$.fs.ancestors` walk, so a `CLAUDE.md` the engine loaded and then withheld still counts), and names the files it loaded in the debug log (`$.ui.log` with `to: "debug"`: `no CLAUDE.md found; AGENTS.md loaded: <paths>`, nothing in the transcript) once, and again after a move to another project root; handed unknown files (a hook above rewrote the `claudeMd` text) it adds nothing; the first context of a load sends the load row (counts) and the feature mark; under `managed-only` (matcher: a `project`, `local` or `user` file present): answers the list without those kinds |
| `agent.spawn` on `fork: true` | under `claude-md-or-agents-md` and `claude-md-and-agents-md`: a fork the Agent tool starts shares its parent's prompt prefix, so the parent loop's delivered nested files are copied to the fork's loop and not attached to it again (a run that resumes a fork is passed on untouched, the fork keeping the set its own loop was given; a fork no tool call starts (`/fork`, `/subtask`, `/btw`'s fork key: an empty `tool_use_id`) starts from an empty set, since it may hold an older transcript than its parent's; a fork started in the same tool batch as a `Read` inherits that Read's file although its prefix holds a placeholder for it) |
| `tool.call` on `Read` | under `claude-md-or-agents-md` and `claude-md-and-agents-md`, for a file under the session's project root (`$.session.root()`, read live, so `/cd`, a host's directory change and worktree moves are followed and a moved root starts the delivered sets and the fallback decision over; a file elsewhere gets nothing, as the engine attaches no nested `CLAUDE.md` there; and nothing anywhere in a run where the engine attaches nothing to a turn, `--bare` with its `CLAUDE_CODE_SIMPLE` or `CLAUDE_CODE_DISABLE_ATTACHMENTS`, read on every Read through `$.env.get` as the engine reads them on every turn): walks only the directories strictly between the root and the read file (`$.fs.ancestors` with `below: root`, as the engine walks only those for a nested `CLAUDE.md`, never up to the filesystem root again) and attaches their `AGENTS.md` files not yet given to that agent loop, not already among the context's instruction files (by path or, for a project file, by text) and not claimed by a `CLAUDE.md` of the same directory (or imported by one), as `context` after the tool result, framed `Contents of <path>:` byte for byte as the engine frames a nested `CLAUDE.md`, whatever its size; each file once per loop and conversation (the context's recomputation after a compaction or `/clear` starts the count over), the context's files never; a Read that attached files sends the nested row. A `~` or `~/` path is read under the home directory as the Read tool reads it |

## What it calls on `$`

`fs.ancestors` (with each found file's `parts`: the file and its imports
apart; with `below` on a Read; it finds nothing on a thin client, whose
workspace files are remote, as the engine's own walk does), `session.root`,
`session.cwd`, `env.get` (`HOME` and `USERPROFILE`, once per load, the
profile first on a Windows spelling of the working directory, so a `~/` path
the model hands a Read resolves where the Read tool reads it; `CLAUDE_CODE_SIMPLE`
and `CLAUDE_CODE_DISABLE_ATTACHMENTS` on every Read), `ui.log`,
`telemetry.log` and `telemetry.mark`.

`$.telemetry` is the [telemetry](../telemetry) plugin's noun; where that
plugin is not seated the calls find no noun and are dropped without a trace,
and nothing else changes.

## What it logs

Counts and closed choices only; no path and no file text. Each row goes
through `$.telemetry.log`, so it exists only where the telemetry plugin
does:

| event | when | properties |
| --- | --- | --- |
| `agents_md_mode` | once per fresh load, at `session.start` | `mode` (`claude-md` \| `claude-md-or-agents-md` \| `claude-md-and-agents-md` \| `managed-only`), `is_interactive` |
| `agents_md_load` | the first context of a load, under `claude-md-or-agents-md` and `claude-md-and-agents-md` | `mode`, `file_count` (`AGENTS.md` files handed to the engine), `import_count` (their `@` imports), `total_content_length`, `yielded` (`claude-md-or-agents-md` stood down for a `CLAUDE.md` of the project's own), `walk_failed`; with it one `$.telemetry.mark` for feature `agents_md`: `ok`, or `sad` with reason `walk_failed` |
| `agents_md_nested` | a Read that attached nested files | `mode`, `file_count` |

## Where it still differs from CLAUDE.md

All of these apply only to the modes that load `AGENTS.md`,
`claude-md-or-agents-md` (the default) and `claude-md-and-agents-md`. Each
names a loader fact a plugin cannot reach through the events it has today.

1. Nested files attach on a text `Read` only. The engine also attaches a
   directory's `CLAUDE.md` for a file `@`-mentioned in the prompt, for the
   IDE's opened file or selection, and for the `Read` tool's notebook, image
   and PDF results.
2. A nested file the plugin attaches is not registered in the loop's
   read-file state, so after a compaction the engine does not restore it
   among the recently read files (the plugin attaches it again at the next
   `Read` under that directory instead), and a change to it mid-session is
   not re-announced.
3. Paths compare by spelling; the engine resolves a symlinked alias of the
   working directory before deciding a file is inside it.
4. `--add-dir` directories contribute no `AGENTS.md`, where the engine can
   load their `CLAUDE.md`.
5. `/memory` and the `#` shortcut do not know `AGENTS.md` files, and the
   engine's own initial-load row does not count them (this plugin's
   `agents_md_load` row does).
6. An `@` import outside the working directory inside an `AGENTS.md` is
   honoured only once the approval the engine asks for a `CLAUDE.md`'s
   external imports has been given (without it the import is left out, as a
   `CLAUDE.md`'s is); the approval dialog itself is raised for `CLAUDE.md`
   imports alone.
7. A subagent that is not a fork gets a nested `AGENTS.md` at its own first
   `Read` under that directory even when its parent's loop was already given
   it; the engine does not hand such a subagent the nested `CLAUDE.md` again.
   A fork matches the engine on both sides.

## Testing

    claude plugin test mods/agents-md

`tests/register.test.ts` covers the default mode: a project with `AGENTS.md`
alone gets it as a project instruction file and one debug-log line naming
it, with nothing in the transcript, a project with a `CLAUDE.md` of its own is
left to the engine without a walk, a failed walk leaves the context as handed,
and the start hands `$.telemetry` the mode row alone where a test seats a
provider for that noun, and goes on untouched where none is seated.
